# MCP Apps Working Group Charter
Source: https://modelcontextprotocol.io/community/working-groups/apps

Charter for the MCP Apps Working Group.

## Group Type

**Working Group**

## Mission Statement

The MCP Apps Working Group defines, evolves, and maintains the official extension for interactive user interfaces over MCP. The working group oversees the extension specification, SDK, reference implementations, security model, conformance work, and guidance so that apps can run safely and consistently across independent MCP hosts.

## Scope

### In Scope

* **Specification Work**: The [MCP Apps extension specification](https://github.com/modelcontextprotocol/ext-apps/tree/main/specification) and related SEPs, covering the areas below under the `io.modelcontextprotocol/ui` namespace.
* **App Lifecycle**: How apps are declared, initialized, persisted, and torn down, including UI resource declaration and tool metadata.
* **App Interaction Model**: The interaction protocol between user, app, and host, such as bi-directional messaging, app tools, etc.
* **Content Types and Rendering Targets**: Support for different content types and methodologies like generative UI, with interoperability with external protocols such as [A2UI](https://a2ui.org/) and [AG-UI](https://ag-ui.com/).
* **Security Model**: The threat model, sandboxing, security policy, permissions, and auditability of UI-initiated actions.
* **SDKs and Reference Implementations**: The [`@modelcontextprotocol/ext-apps`](https://github.com/modelcontextprotocol/ext-apps) SDK, reference host, example servers, and host integration examples.
* **Conformance**: Compatibility tests, app validation, and the definition of conformance requirements for apps and hosts.
* **Cross-Cutting Coordination**: App discovery and metadata (with the Registry WG), UI in agentic flows (with the Agents IG), and per-language SDK support (with the SDK WG).
* **Documentation**: API references, authoring guidance, host integration guidance, starter resources, and examples.

### Out of Scope

* **Core protocol ownership**: Changes to base MCP semantics, transports, or lifecycle are proposed through the [SEP process](/community/sep-guidelines) and owned by the relevant group or Core Maintainers.
* **Host-specific product and design decisions**: Hosts control their user experience and visual design. The WG standardizes the interoperability and security contract.
* **Individual app implementations**: Apps built on the extension remain the responsibility of their authors.
* **General agent orchestration**: Agent loops and sub-agent coordination belong to the Agents IG, and task management belongs to the Tasks and Events WG. This WG covers only the interactive UI surface and its integration points.

### Related Groups

* **Agents IG**: Interactive UI within agentic flows and task lifecycles.
* **[Registry WG](/community/working-groups/registry)**: App discovery, distribution, and metadata.
* **[Security IG](/community/interest-groups/security)**: Sandboxing, permissions, and review of UI-initiated actions.
* **[SDK WG](/community/working-groups/sdk)**: SDK consistency and support outside the TypeScript reference implementation.

## Leadership

| Role | Name | Organization | GitHub | Term |
| - | - | - | - | - |
| Lead | Ido Salomon | MCP-UI | [@idosal](https://github.com/idosal) | Initial |
| Lead | Liad Yosef | MCP-UI / Ora | [@liady](https://github.com/liady) | Initial |
| Lead | Olivier Chafik | Anthropic | [@ochafik](https://github.com/ochafik) | Initial |

## Authority & Decision Rights

| Decision Type | Authority Level |
| - | - |
| Meeting logistics & scheduling | WG Leads (autonomous) |
| Proposal prioritization within WG | WG Leads (autonomous) |
| SEP triage & closure (in scope) | WG Leads (autonomous, with documented rationale) |
| Technical design within scope | WG consensus |
| Spec changes (additive) | WG consensus → Core Maintainer approval |
| Spec changes (breaking/fundamental) | WG consensus → Core Maintainer approval + wider review |
| Scope expansion | Core Maintainer approval required |
| WG Member approval | WG Member sponsors |

## Membership

| Name | Organization | GitHub | Discord | Level |
| - | - | - | - | - |
| Ido Salomon | MCP-UI | [@idosal](https://github.com/idosal) | | Lead |
| Liad Yosef | MCP-UI / Ora | [@liady](https://github.com/liady) | | Lead |
| Olivier Chafik | Anthropic | [@ochafik](https://github.com/ochafik) | | Lead |
| Anton Pidkuiko | Anthropic | [@antonpk1](https://github.com/antonpk1) | | WG Member |
| Max Stoiber | OpenAI | [@mstoiber-oai](https://github.com/mstoiber-oai) | | WG Member |
| Dominic Farolino | Google | [@domfarolino](https://github.com/domfarolino) | | WG Member |

## Operations

| Meeting | Frequency | Duration | Purpose |
| - | - | - | - |
| Working Session | Tri-weekly (Wednesday, 08:00 Pacific) | 60 minutes | Specification review, roadmap discussion, and app/host feedback |

Meetings are published on the [MCP community calendar](https://meet.modelcontextprotocol.io/tag/mcp-apps-wg) under the `#mcp-apps-wg` tag. Agendas and notes are maintained in the public [MCP Apps Working Group agenda](https://docs.google.com/document/d/103S6IjN9D80ntbPIcK3mP_ZWdeFom2Mq8qpkpIsXRVI/edit) and linked from calendar entries.

Discord: `#mcp-apps-wg`

## Resources

* Specification and SDK: [modelcontextprotocol/ext-apps](https://github.com/modelcontextprotocol/ext-apps) (`@modelcontextprotocol/ext-apps`)
* Foundational proposal: [SEP-1865](/seps/1865-mcp-apps-interactive-user-interfaces-for-mcp)
* Guides: [MCP Apps overview](/extensions/apps/overview) and [Build an MCP App](/extensions/apps/build)
* API documentation: [apps.extensions.modelcontextprotocol.io](https://apps.extensions.modelcontextprotocol.io/)
* Work tracking: [ext-apps issues](https://github.com/modelcontextprotocol/ext-apps/issues) and [pull requests](https://github.com/modelcontextprotocol/ext-apps/pulls)

## Deliverables & Success Metrics

### Active Work Items

Live work is tracked in the ext-apps [issue tracker](https://github.com/modelcontextprotocol/ext-apps/issues) and [pull requests](https://github.com/modelcontextprotocol/ext-apps/pulls). Headline workstreams are:

| Item | Status | Target Date | Champion |
| - | - | - | - |
| Specification and SDK evolution: protocol alignment, capability negotiation, versioning, and maintenance of `@modelcontextprotocol/ext-apps` | In Progress | | [@idosal](https://github.com/idosal), [@liady](https://github.com/liady), [@ochafik](https://github.com/ochafik) |
| Address view sprawl across tools and servers (reusable and independent views) | In Progress | | [@mstoiber-oai](https://github.com/mstoiber-oai), [@idosal](https://github.com/idosal), [@liady](https://github.com/liady) |
| Formalize security model and extend sandboxing and permissions | In Progress | | [@idosal](https://github.com/idosal) |
| Experiment with the app tools interaction model (WebMCP approach) | In Progress | | [@ochafik](https://github.com/ochafik) |
| Address dynamic resource content and non-HTML hosts | Draft | | [@liady](https://github.com/liady), [@idosal](https://github.com/idosal) |
| Conformance and cross-host interoperability: official validator, public platform tests, and compatibility reporting | In Progress | | [@idosal](https://github.com/idosal) |
| Developer experience and ecosystem adoption: reference host, authoring tools, examples, documentation, accessibility, and discovery coordination | Maintained | | [@idosal](https://github.com/idosal) |

### Success Criteria

* The extension specification, SDK, reference host, and examples are actively maintained, with responsive triage of specification and SDK issues.
* MCP Apps can run unmodified across multiple major hosts.
* Conforming hosts implement the documented sandboxing, permissions, content security policy, and auditability requirements, verified by the conformance suite.
* Breaking changes are rare, documented, and preceded by an appropriate deprecation and migration path.
* MCP Apps is the standard UI layer of the agentic web.

## Changelog

| Date | Change |
| - | - |
| 2025-11-21 | SEP-1865 proposed, unifying the MCP-UI and OpenAI Apps SDK approaches |
| 2025-12-17 | First MCP Apps Working Group meeting |
| 2026-01-26 | Initial stable MCP Apps extension specification published |
| 2026-01-28 | SEP-1865 marked Final |
| 2026-05-21 | Initial charter |