# Core Primitives Charter
Source: https://modelcontextprotocol.io/community/working-groups/core-primitives

Charter for the MCP Core Primitives Working Group.

## Group Type

**Working Group**

## Mission Statement

The Core Primitives Working Group coordinates proposals that improve MCP's core primitives. The [roadmap](/development/roadmap#4-improved-primitives) names the group under its Improved Primitives priority area. The group currently focuses on tool results: their shape, their stability, and their audience.

## Scope

### In Scope

The group currently focuses on three problems with tool results:

* **Tool result shape**: The result contract mixes format and audience across `content`, `structuredContent`, `outputSchema`, and audience annotations, and specifications, extensions, and host documentation give conflicting guidance on how results are handled. The work covers explicit result selection and routing that is independent of format, and return types that clients can discover before generating code. The problem statement is under review in [core-primitives-wg#2](https://github.com/modelcontextprotocol/core-primitives-wg/pull/2).
* **Tool result stability**: Client implementations have no stability guarantee for tool result types. The same tool and inputs can yield different result schemas across calls, across time, and across clients. The work covers what stability means for a result type, an identity for that type that clients can compare and pin, and how compatible and breaking schema changes are classified and signalled.
* **Tool result audience**: `content` and `structuredContent` encode a result's format and leave its destination open. The model, programmatic code, an MCP App view, and the user can each need different data from the same call. The work covers keeping audience distinct from format in the result contract.

The roadmap also assigns primitive annotations to the group: deciding whether [content annotations](/specification/2026-07-28/server/resources#annotations) apply to tool results and resources, or are deprecated if they are not useful.

The roadmap leaves the rest of the priority area open for the group to define.

### Out of Scope

* **Progressive discovery**: Handled by the [Progressive Disclosure WG](/community/working-groups/progressive-disclosure).

### Related Groups

* **[Progressive Disclosure WG](/community/working-groups/progressive-disclosure)**: Handles progressive discovery, the roadmap item in the same priority area on clients learning a server's tools and resources as they need them.
* **[File Uploads WG](/community/working-groups/file-uploads)**: The roadmap places its work on scoped file operations and filesystem-like resource semantics in the same priority area.

## Leadership

| Role | Name | Organization | GitHub | Term |
| - | - | - | - | - |
| Lead | Kurtis Van Gent | Google | [@kurtisvg](https://github.com/kurtisvg) | To be confirmed |
| Lead | David Soria Parra | Anthropic | [@dsp-ant](https://github.com/dsp-ant) | To be confirmed |

## Authority & Decision Rights

| Decision Type | Authority Level |
| - | - |
| Meeting logistics & scheduling | WG Leads (autonomous) |
| Proposal prioritization within WG | WG Leads (autonomous) |
| SEP triage & closure (in scope) | WG Leads (autonomous, with documented rationale) |
| Technical design within scope | WG consensus |
| Spec changes (additive) | WG consensus → Core Maintainer approval |
| Spec changes (breaking/fundamental) | WG consensus → Core Maintainer approval + wider review |
| Scope expansion | Core Maintainer approval required |
| WG Member approval | WG Member sponsors |

## Operations

| Meeting | Frequency | Duration | Purpose |
| - | - | - | - |
| Working Session | Weekly | 60 minutes | Technical discussion, proposal review |

Meetings are listed on the [community calendar](https://meet.modelcontextprotocol.io/tag/core-primitives-wg).

Repository: [modelcontextprotocol/core-primitives-wg](https://github.com/modelcontextprotocol/core-primitives-wg).

Discord: `#core-primitives-wg`.

## Deliverables & Success Metrics

### Active Work Items

| Item | Status | Target Date | Champion |
| - | - | - | - |
| Tool result shape | Problem statement approved | To be confirmed | Kurtis Van Gent |
| Tool result stability | Problem statement seeking feedback | To be confirmed | David Soria Parra |
| Tool result audience | To be confirmed | To be confirmed | To be confirmed |

Proposals are developed in the [core-primitives-wg repository](https://github.com/modelcontextprotocol/core-primitives-wg).

### Success Criteria

To be defined by the leads.

## Changelog

| Date | Change |
| - | - |
| 2026-11-11 | Initial charter |