# File Uploads Charter
Source: https://modelcontextprotocol.io/community/working-groups/file-uploads

Charter for the MCP File Uploads Working Group.

## Group Type

**Working Group**

## Mission Statement

The File Uploads Working Group exists to define how MCP tools and elicitation requests declare file
inputs so that hosts can present native file pickers and pass user-selected file content to servers.
Today, servers that need a file from the user resort to prose instructions asking for base64 strings
or local paths, which produces inconsistent UX and pushes encoding details onto end users. This WG
will specify a minimal, schema-level mechanism for declaring file inputs and the wire format for
delivering them, anchored on [SEP-2356](https://github.com/modelcontextprotocol/modelcontextprotocol/pull/2356).
As a secondary goal, the WG covers how a tool returns a file that is too large for a JSON-RPC message
or that needs authorization to fetch.

## Scope

### In Scope

* **Specification Work**: SEPs defining declarative file input descriptors on tool input schemas and
  elicitation request schemas, the wire encoding for file content, and host-side handling
  requirements.
* **File Downloads (secondary)**: How a tool returns a file that is too large for a JSON-RPC message
  or that needs authorization to fetch. Upload work takes priority.
* **Reference Implementations**: SDK types and helpers for `FileInputDescriptor`, data URI encoding,
  and a sample host flow demonstrating picker invocation and value substitution.
* **Cross-Cutting Concerns**: Coordination with the MCP Apps WG where embedded UI surfaces present
  their own file pickers, and with the Security IG on host-side validation requirements.
* **Documentation**: Specification sections covering file input declaration and a migration guide
  for servers currently using ad-hoc base64 instructions.

### Out of Scope

* Server-to-client delivery of small files, which Resources and `BlobResourceContents` already cover.
* Changes to the transport layer or session model.

The WG may evaluate approaches such as streaming, chunked transfer, or presigned upload URLs as part
of its design work; whether those land in the initial SEP or a follow-up is a WG decision rather
than a charter constraint.

### Related Groups

* **MCP Apps WG** — embedded app UIs may surface their own file pickers; the descriptor format
  should be reusable in that context.
* **[Security IG](/community/interest-groups/security)** — host-side validation requirements for user-supplied file content (the SEP
  references [OWASP ASVS V5](https://owasp.org/projects/asvs)
  for general upload hygiene).
* **Tool Annotations IG** — file input descriptors are a form of input-parameter metadata and should
  remain consistent with the broader annotation taxonomy.

## Leadership

| Role | Name | Organization | GitHub | Term |
| - | - | - | - | - |
| Lead | Den Delimarsky | Anthropic | [@localden](https://github.com/localden) | Initial |

Sponsored by Den Delimarsky ([@localden](https://github.com/localden)) and Nick Cooper
([@nickcoai](https://github.com/nickcoai)).

## Authority & Decision Rights

| Decision Type | Authority Level |
| - | - |
| Meeting logistics & scheduling | WG Leads (autonomous) |
| Proposal prioritization within WG | WG Leads (autonomous) |
| SEP triage & closure (in scope) | WG Leads (autonomous, with documented rationale) |
| Technical design within scope | WG consensus |
| Spec changes (additive) | WG consensus → Core Maintainer approval |
| Spec changes (breaking/fundamental) | WG consensus → Core Maintainer approval + wider review |
| Scope expansion | Core Maintainer approval required |
| WG Member approval | WG Member sponsors |

## Membership

| Name | Organization | GitHub | Discord | Level |
| - | - | - | - | - |
| Den Delimarsky | Anthropic | [@localden](https://github.com/localden) | | Lead |
| Nick Cooper | OpenAI | [@nickcoai](https://github.com/nickcoai) | | WG Member |
| Olivier Chafik | Anthropic | [@ochafik](https://github.com/ochafik) | | WG Member |

## Operations

| Meeting | Frequency | Duration | Purpose |
| - | - | - | - |
| Working Session | Biweekly | 30 min | Technical discussion, proposal review |

Discord: `#file-uploads-wg`

## Deliverables & Success Metrics

### Active Work Items

| Item | Status | Target Date | Champion |
| - | - | - | - |
| [SEP-2356: Declarative file inputs](https://github.com/modelcontextprotocol/modelcontextprotocol/pull/2356) | Draft | End May | [@ochafik](https://github.com/ochafik) |
| TypeScript SDK reference implementation | — | End May | [@ochafik](https://github.com/ochafik) |
| Reference implementation in a second Tier-1 SDK | — | End June | TBD |

### Success Criteria

* An accepted SEP defining the file input descriptor and wire encoding.
* Reference implementations in at least two Tier-1 SDKs.
* At least one production host rendering a native file picker from the descriptor.
* Conformance test coverage for the new schema keyword.

## Changelog

| Date | Change |
| - | - |
| 2026-04-23 | Initial charter |
| 2026-10-21 | Add file downloads to scope as a secondary item |