# Filesystems Charter
Source: https://modelcontextprotocol.io/community/working-groups/filesystems

Charter for the MCP Filesystems Working Group.

## Group Type

**Working Group**

## Mission Statement

The Filesystems Working Group exists to align MCP Resources with general filesystem semantics, so that MCP clients have
one interface for discovering, retrieving and modifying filesystem-shaped resources across sources, and can do so
efficiently. Agent platforms are converging on presenting services to models as filesystems, and Resources already
addresses content by URI under a [`file://` scheme the specification defines as identifying "resources that behave like
a filesystem"](/specification/draft/server/resources#common-uri-schemes). The WG will determine which filesystem
semantics fit MCP and produce one or more Extensions Track SEPs that apply those semantics consistently to Resources.

## Scope

### In Scope

* **Specification Work**: One or more Extensions Track SEPs defining resource operations, covering:
  1. **Scoped listing and directory traversal.** Investigate hierarchy-aware listing scoped to a URI, including an
     operation that enumerates one level below a URI, analogous to `readdir`, traversal of a whole subtree, and how
     both relate to the existing flat `resources/list` operation.
  2. **Server-side search.** Investigate search and glob matching evaluated by the server, so a client can find content
     without listing and reading every resource. This goes beyond resource templates, which describe the URIs a server
     accepts. Together with scoped listing and traversal, this covers how a client discovers content on a server.
  3. **Read semantics.** Investigate which filesystem read semantics fit MCP, including bulk reads of several URIs in
     one request and whether the protocol can support a `seek` operation.
  4. **Write and metadata operations.** Define create, update, delete, and a metadata read (`stat`) that answers
     existence, size and last-modified for one URI without fetching the body.
  5. **Optimistic concurrency control.** Specify how two writers avoid a lost update, and how a client creates a
     resource under a create-if-absent precondition.
  6. **Typed errors.** Define errors for resource operations, e.g. not found, already exists, precondition failed and
     permission denied, so a client handles a failure the same way across servers. Currently, a missing resource
     returns the generic `-32602` (Invalid Params).
  7. **Change notification and caching.** Specify how filesystem operations interact with
     `notifications/resources/updated`, the time-to-live and cache scope fields `ttlMs` and `cacheScope`, and the
     `lastModified` annotation.
* **Cross-Cutting Concerns**: Reconcile the proposals that extend this primitive into one coherent design.
  [SEP-2571, Resource Submission for Agent Coordination](https://github.com/modelcontextprotocol/modelcontextprotocol/pull/2571)
  proposes `resources/create` and `resources/delete`.
  [SEP-2532, Resource Streaming for Binary Content Delivery](https://github.com/modelcontextprotocol/modelcontextprotocol/pull/2532)
  proposes `resources/stream`.
  [SEP-1708, MCP Client-Brokered Filesystem Access](https://github.com/modelcontextprotocol/modelcontextprotocol/issues/1708)
  proposed a `files/*` method family standing beside Resources, and closed on 23 January 2026.
* **Documentation**: Document the adopted filesystem semantics in the specification, and give server authors guidance
  on choosing between a resource operation and a tool-based one.

### Out of Scope

* A parallel `files/*` primitive standing beside Resources. The WG broadens the existing Resources primitive.
* A complete mapping of POSIX or another operating system's filesystem API. The WG will select the semantics that fit a
  client-server protocol and document the rationale for any exclusions.
* Host-side sandbox and local-disk semantics. The WG standardizes the client and server wire format. How a host
  materializes resources into a filesystem for the model stays a host concern.
* Authorization policy for filesystem operations, beyond stating where the existing MCP authorization specification
  applies.

### Related Groups

* **File Uploads WG.** Both groups transfer content to a server. Coordination is needed on where an upload-oriented flow
  ends and a resource write operation begins. Discovery, search, metadata and small inline writes do not depend on
  large-content transfer, and can progress independently of it. Tools already return resource links, so the groups
  should also agree on whether a tool input that takes a file can take a reference to a Resource.
* **[Skills Over MCP WG](/community/working-groups/skills-over-mcp).** The published
  [Skills extension](/extensions/skills/overview) uses Resources for file reads and defines optional directory reading.
  It does not depend on filesystem write operations; coordinate on future resource operations that affect skills.
* **Agents IG.** Multi-agent and job orchestration systems are the motivating consumers of shared filesystem semantics.

## Leadership

| Role | Name | Organization | GitHub | Term |
| - | - | - | - | - |
| Lead | Sambhav Kothari | Bloomberg | [@sambhav](https://github.com/sambhav) | Initial |
| Lead | Ola Hungerford | Nordstrom | [@olaservo](https://github.com/olaservo) | Initial |
| Lead | Daniel Temesgen | Bloomberg | [@DanielTemesgen](https://github.com/DanielTemesgen) | Initial |

## Authority & Decision Rights

| Decision Type | Authority Level |
| - | - |
| Meeting logistics & scheduling | WG Leads (autonomous) |
| Proposal prioritization within WG | WG Leads (autonomous) |
| SEP triage & closure (in scope) | WG Leads (autonomous, with documented rationale) |
| Technical design within scope | WG consensus |
| Spec changes (additive) | WG consensus → Core Maintainer approval |
| Spec changes (breaking/fundamental) | WG consensus → Core Maintainer approval + wider review |
| Scope expansion | Core Maintainer approval required |
| WG Member approval | WG Member sponsors |

## Membership

| Name | Organization | GitHub | Discord | Level |
| - | - | - | - | - |
| Michael Cheah | Bloomberg | [@michaelcheah](https://github.com/michaelcheah) | | WG Member |

## Operations

| Meeting | Frequency | Duration | Purpose |
| - | - | - | - |
| Working Session | Biweekly | 60 minutes | Technical discussion, proposal review |

Discord: `#filesystems-wg`.

**Note** The cadence above is provisional. This is subject to change once the first working session sets it.

## Deliverables & Success Metrics

### Active Work Items

| Item | Status | Target Date | Champion |
| - | - | - | - |
| SEP: Filesystem Operations for Resources | Ideating | | TBD |
| Take up SEP-2571 with its author | Ideating | | TBD |

The group's first act is to take up SEP-2571 with its author, since it already covers create and delete.

### Success Criteria

* One or more accepted Extensions Track SEPs defining scoped listing and directory traversal, server-side search, and
  the supported read, write and metadata semantics, including bulk reads. The accepted work must record the WG's
  conclusion on `seek`, define an optimistic concurrency control mechanism and a set of typed errors, and specify the
  interaction with `notifications/resources/updated`, `ttlMs`, `cacheScope` and `lastModified`.
* Each proposal in this space resolved. SEP-2571 and SEP-2532 are open at time of writing, and each should end up folded
  in, superseded, or explicitly scoped out.
* Reference implementations in at least two Tier 1 SDKs.
* Two independent server implementations exercising the adopted filesystem operations against a common client.

## Changelog

| Date | Change |
| - | - |
| 2026-10-27 | Add search, bulk reads and typed errors to resource scope |
| 2026-09-10 | Broaden scope to filesystem semantics |
| 2026-08-24 | Initial charter |