# Governance Working Group Charter
Source: https://modelcontextprotocol.io/community/working-groups/governance

Charter for the MCP Governance Working Group.

## Group Type

**Working Group**

## Mission Statement

The Governance Working Group exists to refine, document, and steward MCP's governance processes and community values, providing a single home for revising the project's governance documentation as the project grows. It also serves as an advisory voice channel — surfacing community concerns to Core Maintainers and stewarding the contribution culture that helps people advance through the [contributor ladder](/community/contributor-ladder). Over time the WG aspires to evolve into a standing consultation forum for contested governance decisions and, longer-term, to support representative community participation in the broader MCP organization.

## Scope

### In Scope

* **Governance Documentation Stewardship**: Content under `docs/community/` covering governance, contributor-ladder, sep-guidelines, working-interest-groups, communication, antitrust, and project policies. Editorial revisions land autonomously; substantive revisions start with WG consensus and then follow the route in Authority & Decision Rights below. Pages with an owner assigned outside this WG, and the WG and IG charter pages gated to Core Maintainers by CODEOWNERS, are subject to tighter collaboration with the owner: the WG proposes changes to those; it does not land them.
* **Decision Recording**: Defining what counts as a project decision, who ratifies it, and how it is recorded across meeting notes, GitHub Discussions, and the SEP record.
* **Code of Conduct Stewardship**: Drafting, revising, and maintaining the Code of Conduct text and adjacent reporting/escalation documentation. Content revisions go through WG consensus → Core Maintainer approval.
* **Community Values**: Stewardship of MCP's stated community values, including landing the in-progress values workshop as a public artefact under `docs/community/`.
* **Contribution Culture & Mentorship**: Encouraging mentorship as a culture (not a formal pairings program in v0.1) and stewarding practice for movement across the contributor ladder tiers, in coordination with [SEP-2148](/seps/2148-contributor-ladder).
* **Voice Channel**: Surfacing community concerns from contributors and observers to Core Maintainers in an advisory, non-binding capacity. Concerns arrive in `#governance-wg` or at the monthly working session; the Lead carries those needing Core Maintainer attention to the monthly Core Maintainer plus WG/IG leads meeting.
* **Cross-Cutting Coordination**: Coordination with other WGs and IGs on governance processes that affect them. The WG sets the framework; per-group operations remain with the groups themselves.

### Out of Scope

* **Specification authorship**: Protocol changes go through the [SEP process](/community/sep-guidelines) and the relevant spec-producing Working Group. The Governance WG never owns spec sections. It may sponsor a SEP that changes a governance process.
* **Maintainer selection and succession**: Lead Maintainers appoint Core Maintainers; Core Maintainers approve Maintainers. The WG may recommend process improvements but does not pick people.
* **Individual Code of Conduct moderation decisions**: Receipt, investigation, and adjudication of individual incident reports are not within this WG's purview. The WG's near-term goal is to receive aggregated, anonymized trend reports from whoever performs incident handling, to inform policy revision.
* **Per-SDK governance**: Owned by the [SDK Working Group](/community/working-groups/sdk).
* **Per-WG/IG internal operations**: Each group runs its own meetings, prioritisation, and member coordination; the Governance WG sets framework only.
* **Maintainer disputes and interpersonal conflict resolution outside the Code of Conduct**: Explicitly out of scope for v0.1. Scoping a possible escalation path is a candidate future deliverable; claiming the role itself is not.

### Related Groups

* **Core Maintainers** — material governance changes, Code of Conduct content revisions, and contributor ladder structural changes require Core Maintainer approval, by the route in Authority & Decision Rights below. The Lead represents the WG at the monthly Core Maintainer plus WG/IG leads meeting and surfaces community concerns there in an advisory capacity.
* **All other Working Groups and Interest Groups** — the WG sets the governance framework that all groups inherit ([charter template](/seps/2149-working-group-charter-template), decision rights, meeting requirements). Per-group operations remain with the groups themselves. Interest groups route governance questions here.
* **SDK Working Group** — coordination on the boundary between project-wide governance and per-SDK governance, which lives there.
* **Future Code of Conduct handling body** — once the CoC reporting/handling path is formalised, the body that handles individual incidents will share aggregated, anonymised trend reports with the WG to inform policy revision.

## Leadership

| Role | Name | Organization | GitHub | Term |
| - | - | - | - | - |
| Lead (Interim) | Sarah Novotny | Independent (contract Anthropic) | [@sarahnovotny](https://github.com/sarahnovotny) | NTE 1-year |

Sponsored by David Soria Parra ([@dsp-ant](https://github.com/dsp-ant)).

### Lead Selection & Succession

The current Lead serves an interim term of no more than one year from the charter approval date
recorded in the Changelog. When a Lead seat opens — the interim term ends, a Lead steps down, or
the WG agrees to add a seat — the WG selects future Leads as follows:

* Any WG Member may self-nominate or be nominated by another WG Member.
* Candidates must meet the Lead requirements in the
  [Working and Interest Groups](/community/working-interest-groups) documentation, and the group's
  leadership must retain sponsorship from at least two Core Maintainers or one Lead Maintainer.
* Selection is by WG consensus using the standard decision-making process (lazy consensus, falling
  back to a formal vote), then ratified by Core Maintainers as a charter amendment, since the
  Leadership table is part of this charter.
* The org-diversity invariant (no more than 2 Leads from any single organisation; see Membership)
  is enforced at selection time.

## Authority & Decision Rights

| Decision Type | Authority Level |
| - | - |
| Meeting logistics & scheduling | WG Leads (autonomous) |
| WG roadmap and review-queue submissions | WG Leads (autonomous) |
| Proposal prioritisation within WG | WG Leads (autonomous) |
| Editorial revisions to existing governance docs (typos, clarifications, link fixes) | WG Leads (autonomous, with documented rationale) |
| Amendments to [Governance](/community/governance) | WG consensus to recommend → Lead Maintainer proposes → [amendment procedure](/community/governance#amendments) |
| Substantive revisions to other governance docs | WG consensus to sponsor → [Process SEP](/community/sep-guidelines#sep-types) → Core Maintainer vote |
| New governance policy | WG consensus to sponsor → [Process SEP](/community/sep-guidelines#sep-types) → Core Maintainer vote |
| New doc under `docs/community/` that sets no policy | WG consensus → Core Maintainer approval |
| Changes to a page owned outside this WG | Proposed to that owner; owner decides |
| Code of Conduct content revision | WG consensus → Core Maintainer approval |
| Code of Conduct individual incident handling | Out of scope (handled elsewhere) |
| Contributor ladder structural changes | WG consensus to sponsor → [Process SEP](/community/sep-guidelines#sep-types) → Core Maintainer vote + community comment period |
| Onboarding & mentorship culture and practice docs | WG consensus (autonomous) |
| Surfacing community concerns to Core Maintainers | WG consensus (advisory; non-binding) |
| Scope expansion | Core Maintainer approval required |
| Amendments to this charter | WG consensus → Core Maintainer approval |
| WG Member approval | WG Member sponsors (subject to org-diversity cap; see Membership) |

The "editorial vs. substantive" line is intentionally narrow: typos, clarifications, broken-link fixes, and rewordings that do not change meaning are editorial. Anything that changes the meaning, scope, or applicability of an existing rule is substantive.

Pull request creation on the specification repository is limited to
[members](/community/contributor-ladder#member) of the `modelcontextprotocol` GitHub organization.
WG Members who are not organization members draft governance doc changes from a fork or a WG-owned
repository; an organization member in the WG opens the pull request and names the author.

## Membership

Membership eligibility follows the standard WG model defined in the [Working and Interest Groups](/community/working-interest-groups) documentation. To become a WG Member: sustained participation over 3 months, meaningful contributions (for this WG: governance doc drafting, reviews, or discussion facilitation), nomination by an existing WG Member or Lead, and no objections from Leads, Core Maintainers, or Lead Maintainers within 7 days. One additional structural rule applies: **no more than 2 Leads from any single organisation**. This invariant is maintained throughout each term.

| Name | Organization | GitHub | Discord | Level |
| - | - | - | - | - |
| Sarah Novotny | Independent (contract Anthropic) | [@sarahnovotny](https://github.com/sarahnovotny) | @sarahnovotny | Lead |
| Andreas Schlapbach | TBD | [@schlpbch](https://github.com/schlpbch) | | WG Member |
| Lin Sun | Solo.io | [@linsun](https://github.com/linsun) | | WG Member |
| Peder Holdgaard Pedersen | Saxo Bank / MCP Maintainer & Community Moderator | [@PederHP](https://github.com/PederHP) | @pederhp | WG Member |

## Operations

| Meeting | Frequency | Duration | Purpose |
| - | - | - | - |
| Working Session | Monthly | 60 min | Doc work, member coordination, scheduled deliberation |

The monthly working session is a standing slot and is not cancelled for lack of an agenda. Leads
publish an agenda in `#governance-wg` at least 48 hours ahead when items are known. If three
consecutive sessions draw neither attendance nor agenda items, the Leads propose a reduced cadence
or retirement to the Core Maintainers.

Meeting invites are created from a project account, so any attendee can start and record a session.

The WG does not run office hours. Open Q\&A happens in `#governance-wg` and at project-wide Core
Maintainer office hours.

Discord: `#governance-wg`

GitHub Discussions: `Meeting Notes - Governance WG` (category to be created during charter setup).
Discussions in the specification repository are reserved for meeting notes.

The WG keeps its notes, roadmap, and meeting information in the standard shape expected of every
group.

## Deliverables & Success Metrics

### Active Work Items

| Item | Status | Target Date | Champion |
| - | - | - | - |
| Decision-recording convention: what is decided, who ratifies, where | Planning | 2027-01-31 | Sarah Novotny |
| Community values doc public under `docs/community/` | In progress | 2027-02-28 | Sarah Novotny |
| Code of Conduct reporting and handling path formalised | Planning | 2027-03-31 | TBD |
| Onboarding & mentorship culture doc | Planning | 2027-04-30 | TBD |
| "State of MCP Community" cadence + first published post | Planning | 2027-05-31 | TBD |
| "Ways to contribute beyond code" page | Planning | 2027-05-31 | TBD |

### Success Criteria

Horizons run from the charter approval date in the Changelog. The dates below assume approval in
November 2026.

**Six months (by 2027 Q2):**

* Decision-recording convention adopted and applied to at least 3 recorded meetings.
* Values doc landed in `docs/community/`, with at least 3 substantive community comments received on the draft beforehand.
* "Meeting Notes - Governance WG" Discussions category live; notes posted from every monthly working session held.
* Org-diversity invariant maintained throughout the term: no more than 2 Leads from any single organisation.
* Lead attended the monthly Core Maintainer plus WG/IG leads meeting at least 4 times.

**Twelve months (by 2027 Q4):**

* Second "State of MCP Community" post published.
* Onboarding & mentorship culture has produced at least 3 tier-promotion mentions citing the WG's work.
* WG advisory inputs to Core Maintainers documented in at least 1 contested governance decision.
* No session cancelled for lack of an agenda in the preceding 6 months, or a documented cadence change.

**Stretch (not required for "success", tracked):**

* Aggregated, anonymised Code of Conduct trend report received from the formalised CoC handling body, informing policy revision.

These criteria are deliberately conservative for v0.1 and may be revised as the group coalesces; revisions are tracked in the Changelog below.

## Charter Updates

This charter is a v0.1 document and is expected to be revised as the group coalesces. Updates
follow the
[charter amendment](/community/working-interest-groups#amending-or-retiring-a-group) process defined for
all groups: proposal by a Lead or Core Maintainer, approval by Core Maintainers. Within the WG,
amendment proposals need WG consensus first, then Core Maintainer approval. Editorial fixes (typos, broken links, rewordings that do
not change meaning) may land autonomously per the editorial/substantive distinction above. All
amendments are recorded in the Changelog below.

## Changelog

| Date | Change |
| - | - |
| 2026-05-06 | Initial charter |
| 2026-10-08 | Aligned with the WG/IG model from 2026-09 |
| 2026-10-11 | Charter approved by Core Maintainers |
| 2026-12-17 | Matched change routes and PR access to current policy |