# Infrastructure Charter
Source: https://modelcontextprotocol.io/community/working-groups/infrastructure

Charter for the MCP Infrastructure Working Group.

## Group Type

**Working Group**

## Mission Statement

The Infrastructure Working Group builds and maintains MCP's shared infrastructure and automation. It makes routine administration self-service for maintainers and contributors. Governance defines who can do what; Infra implements those decisions through standard tools and workflows.

## Scope

### In Scope

* **Access and accounts:** Organization invitations, team membership, permissions, and account provisioning. This includes letting authorized leads of MCP working groups invite contributors to the organization and manage access for their own groups, including contributors who cannot yet open pull requests.
* **GitHub administration:** Creating and configuring repositories, managing teams and access, and automating common administrative tasks.
* **Group setup:** Setting up repositories, permissions, email, meetings, and other resources for approved MCP groups.
* **Meetings and communication:** Google Workspace accounts, aliases, mailing lists, calendars, scheduling, agendas, and notifications. Discord integrations and MCP bridges for important project events.
* **Shared services:** Improving MCP's [planning](https://plan.modelcontextprotocol.io), [voting](https://voting.modelcontextprotocol.io), and [meeting](https://meet.modelcontextprotocol.io) services with their current owners.
* **Hosting and publishing:** Websites, documentation hosting, CI/CD, deployment, package publishing access, domains, DNS, and certificates.
* **Supporting resources:** Compute, storage, credentials, and other infrastructure MCP needs now or adopts later.
* **Maintenance:** Monitoring, upgrades, recovery, ownership changes, and removal of unused resources.

The Infrastructure WG should start with gaps and repeated manual work. Infrastructure that works well should stay in place. Changes to an existing setup or its ownership should be agreed with its owners.

The Infrastructure WG should build on existing repositories and tools. Shared workflows should make resources easy to create, manage, and remove. Configuration and changes should be recorded so they can be reviewed and reproduced.

### Out of Scope

* Setting governance policy, deciding who holds a role, or changing approval requirements.
* Setting voting rules, moderation policy, or communications policy.
* Protocol and SDK design, release decisions, website content, and other groups' roadmaps.
* Taking over services or requiring migrations without agreement from their owners.
* Infrastructure for individuals, companies, or third-party MCP deployments.

### Related Groups

* **SDK WG and SDK maintainers:** The Infrastructure WG provides shared tools for repository setup, access, CI, and publishing. SDK maintainers keep responsibility for their SDKs and releases.
* **Other WGs and IGs:** The Infrastructure WG provides tools for group setup, membership, communication, and infrastructure. Each group keeps responsibility for its work and services.

## Leadership

| Role | Name | Organization | GitHub | Term |
| - | - | - | - | - |
| Lead | David Soria Parra (DSP) | Anthropic | [@dsp](https://github.com/dsp), [@dsp-ant](https://github.com/dsp-ant) | Initial |
| Lead | Den Delimarsky | Anthropic | [@localden](https://github.com/localden) | Initial |
| Lead | Sambhav Kothari | Bloomberg | [@sambhav](https://github.com/sambhav) | Initial |

## Authority & Decision Rights

This table covers decisions about the Infrastructure WG's own work.

| Decision Type | Authority Level |
| - | - |
| Meeting logistics and scheduling | Infrastructure WG Leads (autonomous) |
| Infrastructure WG priorities | Infrastructure WG Leads (autonomous) |
| Infrastructure and automation design within scope | Infrastructure WG consensus |
| Routine maintenance of Infrastructure WG-owned infrastructure | Infrastructure maintainers, within agreed policy |
| Changes to another team's infrastructure | Agreement with the responsible owners |
| Infrastructure WG scope expansion | Core Maintainer approval required |
| Infrastructure WG Member approval | Infrastructure WG Member sponsors |

## Membership

The initial Leads are listed above. The Infrastructure WG will record additional members and their participation levels as they join. Access is managed in [modelcontextprotocol/access](https://github.com/modelcontextprotocol/access).

## Operations

The Infrastructure WG tracks tasks in GitHub issues in the relevant repositories. A shared GitHub Project board will track priorities, owners, status, and target dates. The board will be linked here once created. Contributors can take on tasks based on their availability.

| Meeting | Frequency | Duration | Purpose |
| - | - | - | - |
| Working session | As needed initially | To be agreed | Review priorities, designs, and ongoing work |

Coordination starts in the Infrastructure Working Group discussion on MCP's Discord. Links to the Infrastructure WG channel and meeting notes will be added once confirmed. Meetings will be published at [meet.modelcontextprotocol.io](https://meet.modelcontextprotocol.io).

The [Working and Interest Groups governance rules](/community/working-interest-groups) apply.

## Deliverables & Success Metrics

### Active Work Items

The Infrastructure WG's deliverables are working infrastructure, automation repositories, and documentation for using and maintaining them. Initial work should build on [modelcontextprotocol/access](https://github.com/modelcontextprotocol/access) and the existing service repositories.

The first priorities come from the founding discussion: access and account provisioning, organization invitations, planning and voting tools, meetings, and Discord notifications and MCP bridges. The initial deliverables are listed below. Tasks, owners, dates, and progress will be tracked on the board.

* Let authorized leads of MCP working groups invite contributors to the organization and manage access for their own groups
* Improve account, email, and permission provisioning
* Improve planning, voting, and meeting services
* Automate meeting setup, calendars, agendas, and notifications
* Add Discord notifications and MCP bridge support for important events
* Automate group setup and routine repository administration
* Provide shared workflows for hosting, deployment, DNS, and supporting resources
* Document existing infrastructure, its owners, and remaining manual tasks

### Success Criteria

* Maintainers and contributors can complete routine administrative tasks through self-service workflows, with approvals defined by project governance.
* Routine requests take less time and require fewer manual steps. The Infrastructure WG measures both before and after automation.
* The same roles and approval rules are applied consistently across supported systems.
* Maintainers use shared workflows for common tasks. The Infrastructure WG tracks adoption and failures.
* Resources managed by the Infrastructure WG have a named owner, recorded configuration, and instructions for maintenance, recovery, and removal.
* Automation supports access changes, ownership transfers, and cleanup as well as initial setup. Steps that still need manual action are documented.

## Changelog

| Date | Change |
| - | - |
| 2026-09-22 | Initial draft with David Soria Parra, Sambhav Kothari, and Den Delimarsky as Leads. |