# Inspector V2 Working Group Charter
Source: https://modelcontextprotocol.io/community/working-groups/inspector-v2

Charter for the Inspector V2 Working Group, a Working Group of the Model Context Protocol community.

## Group Type

Working Group

## Mission Statement

The Inspector V2 Working Group is building Inspector V2, a new web-based MCP inspector redesigned from the ground up for maintainability and reliability. The group delivers a shared Inspector Core architecture that maximizes code reuse across Web, CLI, and TUI implementations, together with a comprehensive testing apparatus. This effort requires cross-maintainer collaboration because it spans UI, protocol tooling, and test infrastructure that no single maintainer owns today.

## Scope

### In Scope

* The `modelcontextprotocol/inspector` repository, including:
* **Inspector Core** — a new shared-code architecture that provides common MCP and protocol interfaces for all Inspector front-ends.
* **Web Inspector UI** — browser-based inspector built on Mantine and TypeScript.
* **CLI Inspector** — command-line interface sharing Inspector Core.
* **TUI Inspector** — terminal UI sharing Inspector Core.
* **Testing apparatus** — shared test harnesses, fixtures, and integration tests across all Inspector surfaces.
* Deprecation and migration of the existing Inspector on `main` to a `v1.x` maintenance branch.
* Adoption of MCP TypeScript SDK V2 inside Inspector Core once available.

### Out of Scope

* The core MCP specification.
* MCP SDK maintenance (TypeScript, Python, or any other language SDK).
* MCP server implementations.

### Related Groups

* **SDK WG** — Inspector Core consumes the TypeScript SDK; coordination required for SDK V2 adoption.
* **MCP Apps WG** — shared surface area around client/app ergonomics and inspection workflows.
* **[Authorization IG](/community/interest-groups/auth)** — authentication flows exercised by Inspector when connecting to protected servers.
* **Registry WG** — discovery and metadata surfaces that Inspector presents to users.

## Leadership

| Role | Name | Organization | GitHub | Term |
| - | - | - | - | - |
| WG Lead | Cliff Hall | Futurescale | [@cliffhall](https://github.com/cliffhall) | Ongoing |
| WG Lead | Ola Hungerford | Nordstrom | [@olaservo](https://github.com/olaservo) | Ongoing |
| WG Lead | Bob Dickinson | TeamSpark.ai | [@BobDickinson](https://github.com/BobDickinson) | Ongoing |

## Authority & Decision Rights

| Decision Type | Authority Level |
| - | - |
| Meeting logistics & scheduling | WG Leads (autonomous) |
| Proposal prioritization within WG | WG Leads (autonomous) |
| SEP triage & closure (in scope) | WG Leads (autonomous, with documented rationale) |
| Technical design within scope | WG consensus |
| Spec changes (additive) | WG consensus → Core Maintainer approval |
| Spec changes (breaking/fundamental) | WG consensus → Core Maintainer approval + wider review |
| Scope expansion | Core Maintainer approval required |
| WG Member approval | WG Member sponsors |

## Membership

| Name | Organization | GitHub | Discord | Level |
| - | - | - | - | - |
| Cliff Hall | Futurescale | [@cliffhall](https://github.com/cliffhall) | seaofarrows | Maintainer |
| Ola Hungerford | Nordstrom | [@olaservo](https://github.com/olaservo) | olaservo | Maintainer |
| Bob Dickinson | TeamSpark.ai | [@BobDickinson](https://github.com/BobDickinson) | rddthree | Maintainer |
| Tobin South | Anthropic | [@tobinsouth](https://github.com/tobinsouth) | tobinsouth | Member |

## Operations

| Meeting | Frequency | Duration | Purpose |
| - | - | - | - |
| Working Session | Weekly, Wednesdays 11:00 America/New_York | 60 minutes | Technical discussion, proposal review |

Meetings are held at [meet.modelcontextprotocol.io/tag/inspector-v2-wg](https://meet.modelcontextprotocol.io/tag/inspector-v2-wg). Agendas are posted at least 7 days in advance per current MCP meeting policy. Meeting notes are published to the [Meeting Notes — Inspector V2 WG](https://github.com/modelcontextprotocol/modelcontextprotocol/discussions/categories/meeting-notes-inspector-v2-wg) discussion category in the `modelcontextprotocol/modelcontextprotocol` repository.

**Communication channels**

* Primary channel: `#inspector-v2-wg` on the MCP Discord.
* Async discussion: GitHub Discussions in `modelcontextprotocol/inspector`.
* Quarterly updates: posted to the WG's GitHub Discussions category.

## Deliverables & Success Metrics

### Active Work Items

| Work Item | Status | Owner(s) |
| - | - | - |
| Web Inspector UI (Mantine / TypeScript) — dumb components with real MCP/Core interfaces | In Progress | Cliff Hall, Ola Hungerford |
| Inspector Core shared-code architecture | In Progress | Bob Dickinson |
| CLI Inspector and TUI Inspector | In Progress | Bob Dickinson |
| Migration of existing Inspector on `main` to `v1.x` maintenance branch | Planning | WG Leads |
| Testing apparatus across Core, Web, CLI, and TUI | Planning | WG Leads |
| Inspector Core adoption of MCP TypeScript SDK V2 | Blocked (gated by TS SDK WG) | Bob Dickinson |

### Success Criteria

1. **End of Q1** — Web UI complete with "dumb" components wired to real MCP/Inspector Core interfaces.
2. **End of Q1** — Inspector Core architecture finalized.
3. **End of Q2** — Inspector Core merged to `v2/main` and working end-to-end with the Web UI.
4. **End of Q2** — CLI and TUI Inspectors merged to `v2/main` and working end-to-end with Inspector Core.
5. **End of Q2** — Existing Inspector on `main` moved to the `v1.x` branch and officially deprecated.
6. **End of Q2** — New Inspector family (Web, CLI, TUI) published and generally available.
7. **End of Q3** — Inspector Core running on MCP TypeScript SDK V2 (gated by the TypeScript SDK WG's delivery schedule).

## Changelog

| Date | Change | Author |
| - | - | - |
| 2026-04-11 | Initial charter adopted for SEP-2149 compliance. | Cliff Hall (Co-Lead) |