# Interceptors Charter
Source: https://modelcontextprotocol.io/community/working-groups/interceptors

Charter for the MCP Interceptors Working Group.

## Group Type

**Working Group**

## Mission Statement

The Interceptors Working Group exists to standardize how context operations are intercepted, validated, and transformed at key points in the agentic lifecycle. This covers MCP-defined operations such as tool invocations, resource access, prompt handling, sampling, and elicitation, as well as any other operation that shapes agent context — including LLM completions and custom application-specific workflows. The ecosystem is developing a sprawling landscape of sidecars, proxies, and gateways for cross-cutting concerns that are largely non-reusable and non-interoperable, creating an M × N integration problem. The WG will produce specification extensions and reference implementations that define interceptors as a new MCP primitive with two types — validators (inspect and return pass/fail decisions) and mutators (transform context payloads) — discoverable and invocable through MCP's existing JSON-RPC patterns across deployment models including in-process, sidecar, and remote service.

## Scope

### In Scope

* **Specification Work**: SEPs defining the interceptor primitive — validator and mutator types, lifecycle event hooks for MCP operations (tool calls, resource reads, prompt gets, sampling, elicitation) and extensible to non-MCP context operations (LLM completions, custom workflows), trust-boundary-aware execution model, priority-based chain ordering, and audit mode semantics.
* **Reference Implementations**: Multi-language SDK libraries for building interceptors, sample interceptors (PII redaction, schema validation, audit logging), a common interceptor sidecar/proxy runtime, and a CLI client for interceptor invocation and testing.
* **Cross-Cutting Concerns**: Transport-level interception points, gateway-based deployment patterns, and interplay with routing and policy layers (see Related Groups).
* **Documentation**: Specification sections covering interceptor authoring, deployment models (in-process, sidecar, remote service), chain configuration, and migration guidance from ad-hoc middleware approaches.

### Out of Scope

* Client-specific hook implementation details (e.g., Claude Code's internal hook execution engine) — the WG standardizes the protocol-level interface, not host internals.
* Transport-layer wire format or session model changes (owned by the Transports WG).
* General-purpose middleware or proxy infrastructure beyond what the MCP protocol requires.

### Related Groups

* **[Transports WG](/community/working-groups/transports)** — interceptors operate on MCP message flows whose delivery behavior depends on the transport; coordination needed on transport-level interception points.
* **Gateways IG** — gateways are a key deployment model for interceptors; coordination needed on gateway-based interceptor patterns and shared concerns around routing, policy, and observability.

## Leadership

| Role | Name | Organization | GitHub | Term |
| - | - | - | - | - |
| Lead | Sambhav Kothari | Bloomberg | [@sambhav](https://github.com/sambhav) | Initial |
| Lead | Peder Holdgaard Pedersen | Saxo Bank | [@PederHP](https://github.com/PederHP) | Initial |
| Lead | Kurt Degiorgio | Bloomberg | [@degiorgio](https://github.com/degiorgio) | Initial |
| Lead | Uk-Jae Jeong | Bloomberg | [@jeongukjae](https://github.com/jeongukjae) | Initial |
| Lead | Ola Hungerford | Nordstrom | [@olaservo](https://github.com/olaservo) | Initial |

## Authority & Decision Rights

| Decision Type | Authority Level |
| - | - |
| Meeting logistics & scheduling | WG Leads (autonomous) |
| Proposal prioritization within WG | WG Leads (autonomous) |
| SEP triage & closure (in scope) | WG Leads (autonomous, with documented rationale) |
| Technical design within scope | WG consensus |
| Spec changes (additive) | WG consensus → Core Maintainer approval |
| Spec changes (breaking/fundamental) | WG consensus → Core Maintainer approval + wider review |
| Scope expansion | Core Maintainer approval required |
| WG Member approval | WG Member sponsors |

## Operations

| Meeting | Frequency | Duration | Purpose |
| - | - | - | - |
| Working Session | Biweekly | 60 minutes | Technical discussion, proposal review |

## Resources

* Experimental extension repository: [modelcontextprotocol/experimental-ext-interceptors](https://github.com/modelcontextprotocol/experimental-ext-interceptors)
* Motivation: [SEP-1763](https://github.com/modelcontextprotocol/modelcontextprotocol/issues/1763)

## Deliverables & Success Metrics

### Active Work Items

| Item | Status | Target Date | Champion |
| - | - | - | - |
| SEP-1763: Interceptors | Draft | | TBD |
| Sample interceptors (PII redaction, schema validation, audit logging) | In Progress | | TBD |
| Common interceptor sidecar runtime | Ideating | | TBD |
| CLI client for interceptor invocation and testing | Ideating | | TBD |
| Reference implementation in Go SDK | In Progress | | TBD |
| Reference implementation in C# SDK | In Progress | | TBD |

### Success Criteria

* An accepted SEP defining the interceptor primitive (validators, mutators), lifecycle event hooks, and trust-boundary-aware chain execution.
* Reference implementations in at least two Tier-1 SDKs (Go, C#).
* A common interceptor sidecar runtime enabling platform teams to deploy interceptors without modifying individual MCP servers.
* CLI tooling for interceptor invocation and testing.
* Demonstrated interoperability across deployment models (in-process, sidecar, remote service).

## Changelog

| Date | Change |
| - | - |
| 2026-04-21 | Initial charter |