# Working Groups Overview
Source: https://modelcontextprotocol.io/community/working-groups/overview

Current MCP working groups, their leads, channels, and focus.

Working groups deliver concrete outcomes such as SEPs, extensions, and code. Each runs under a charter that sets its scope, leads, and operations. This page lists the active working groups. The [Working groups and interest groups](/community/working-interest-groups) page explains how groups work and how to join or form one, and the [charter template](/community/charter-template) covers submitting a charter.

| Working group | Leads | Discord | Focus |
| - | - | - | - |
| [Apps](/community/working-groups/apps) | [Ido Salomon](https://github.com/idosal), [Liad Yosef](https://github.com/liady), [Olivier Chafik](https://github.com/ochafik) | `#mcp-apps-wg` | Official extension for interactive user interfaces over MCP |
| [Core Primitives](/community/working-groups/core-primitives) | [Kurtis Van Gent](https://github.com/kurtisvg), [David Soria Parra](https://github.com/dsp-ant) | `#core-primitives-wg` | Tool result shape, stability, and audience under the roadmap's Improved Primitives area |
| [File Uploads](/community/working-groups/file-uploads) | [Den Delimarsky](https://github.com/localden) | `#file-uploads-wg` | Declaring file inputs for tools and elicitation so hosts can offer native file pickers |
| [Filesystems](/community/working-groups/filesystems) | [Sambhav Kothari](https://github.com/sambhav), [Ola Hungerford](https://github.com/olaservo), [Daniel Temesgen](https://github.com/DanielTemesgen) | `#filesystems-wg` | Aligning MCP Resources with general filesystem semantics |
| [Governance](/community/working-groups/governance) | [Sarah Novotny](https://github.com/sarahnovotny) | `#governance-wg` | Refining, documenting, and stewarding MCP governance processes and community values |
| [Infrastructure](/community/working-groups/infrastructure) | [David Soria Parra](https://github.com/dsp-ant), [Den Delimarsky](https://github.com/localden), [Sambhav Kothari](https://github.com/sambhav) | Not listed yet | Shared project infrastructure and automation that makes routine administration self-service |
| [Inspector V2](/community/working-groups/inspector-v2) | [Cliff Hall](https://github.com/cliffhall), [Ola Hungerford](https://github.com/olaservo), [Bob Dickinson](https://github.com/BobDickinson) | `#inspector-v2-wg` | A new web-based MCP inspector with a shared core across Web, CLI, and TUI |
| [Interceptors](/community/working-groups/interceptors) | [Sambhav Kothari](https://github.com/sambhav), [Peder Holdgaard Pedersen](https://github.com/PederHP), [Kurt Degiorgio](https://github.com/degiorgio), [Uk-Jae Jeong](https://github.com/jeongukjae), [Ola Hungerford](https://github.com/olaservo) | Not listed yet | Standardizing how context operations are intercepted, validated, and transformed |
| [Progressive Disclosure](/community/working-groups/progressive-disclosure) | [Tapan Chugh](https://github.com/chughtapan), [Sam Morrow](https://github.com/SamMorrowDrums) | `#progressive-disclosure-wg` | Exploring how MCP primitives might be organized beyond flat lists |
| [Registry](/community/working-groups/registry) | [Radoslav Dimitrov](https://github.com/rdimitrov) | `#registry-dev` | Building and maintaining the official MCP Registry and its server metadata ecosystem |
| [SDK](/community/working-groups/sdk) | [Felix Weinberger](https://github.com/felixweinberger) | `#general-sdk-dev` | Keeping the official SDKs consistent, conformant, and current with the specification |
| [Server Card](/community/working-groups/server-card) | [David Soria Parra](https://github.com/dsp-ant), [Sam Morrow Drums](https://github.com/SamMorrowDrums) | `#server-card-wg` | Discovery of MCP servers through a standardized Server Card document |
| [Skills Over MCP](/community/working-groups/skills-over-mcp) | [Ola Hungerford](https://github.com/olaservo), [Peter Alexander](https://github.com/poita), [Sambhav Kothari](https://github.com/sambhav) | `#skills-over-mcp-wg` | How agent skills are discovered, distributed, and consumed through MCP |
| [Tasks and Events](/community/working-groups/tasks-events) | [Clare Liguori](https://github.com/clareliguori), [Peter Alexander](https://github.com/poita), [Luca Chang](https://github.com/LucaButBoring), [Caitie McCaffrey](https://github.com/CaitieM20) | Not listed yet | Continuing Tasks development and defining how servers push state change notifications |
| [Transports](/community/working-groups/transports) | [Kurtis Van Gent](https://github.com/kurtisvg), [Shaun Smith](https://github.com/evalstate) | `#transports-wg` | Evolving transport bindings and transport-adjacent protocol architecture |