# Progressive Disclosure Charter
Source: https://modelcontextprotocol.io/community/working-groups/progressive-disclosure

Charter for the MCP Progressive Disclosure Working Group.

## Group Type

**Working Group**

## Mission Statement

The Progressive Disclosure Working Group explores how MCP Primitives (Tools, Resources, Prompts, Tasks) might be organized, beyond the flat lists maintained by the protocol, and how such organization might benefit both MCP servers and clients. The group documents diverse requirements from clients, servers, and gateways, supports reference extensions of varied organization strategies, and feeds recommendations into the [SEP process](/community/sep-guidelines) rather than picking a single canonical pattern early.

## Scope

### In Scope

* **Requirements gathering**: documenting use cases and constraints
* **Pattern exploration**: testing and evaluating various approaches
* **Proof of concepts**: maintaining a shared repository of reference implementations and experimental findings

### Out of Scope

* **Approving spec changes**: this WG does not have authority to approve protocol changes; recommendations flow through the SEP process
* **Implementation mandates**: the group can document patterns but cannot require specific client or server behavior

### Related Groups

* **[Tool Annotations IG](/community/interest-groups/tool-annotations)** - annotation-based filtering and selection of primitives intersects with how primitives are organized and surfaced
* **[Skills Over MCP WG](/community/working-groups/skills-over-mcp)** - maintains the published [Skills extension](/extensions/skills/overview); skill discovery and progressive disclosure overlap with grouping

## Problem Statement

Flat lists of MCP primitives can be long and cumbersome to work with for several reasons. Many such problems are within the scope of this group, but some are not.

**Within Scope**

* **Context overload** - when loaded into the context of an LLM, a primitive list can overwhelm the model and lead to confusion and poor selection
* **Inefficient operations** - long lists in the context consume many tokens, which increases processing cost and response latency
* **Poor developer experience** - the lack of organizational tools for primitives makes them harder to manage and maintain

**Beyond Scope**

* **Organization for security** - organizing and disclosing primitives to clients based on their privilege level is an important problem but beyond this group's mandate
* **Organizing MCP servers** - server discovery and registry schema decisions belong to the [Registry WG](/community/working-groups/registry), with skill-distribution requirements contributed by the Skills Over MCP WG

## Goals

1. **Documenting requirements and experiences** - document diverse requirements for the different clients, servers, and gateways that implement these extensions. We will **not** try to find consensus early on, but aim to document the trade-offs based on feedback from real-world experience.
2. **Reference extensions** - many possible organization mechanisms are emerging, and it may be too early to select one canonical pattern. Different servers are implementing similar features, but the lack of standardization limits clients' ability to leverage them effectively. This group will support reference extensions of varied organization strategies, e.g., grouping, tool-search, code-mode.
3. **Evangelizing standards** - invite feedback from developers and maintainers of large MCP servers and clients to migrate away from bespoke implementations toward standardized extensions.

## Organization Strategies

See [Approaches](https://github.com/modelcontextprotocol/progressive-disclosure-wg/blob/main/docs/approaches.md) for detailed descriptions of each strategy, including prior art, examples, and discussion links.

## WG Principles

1. **Document discussions** - the WG aims to document the trade-offs and discussions rather than dictate one specific implementation. Prefer GitHub Discussions on the WG repository over prolonged Discord threads. Meeting notes from synchronous WG calls are also uploaded to GitHub Discussions for future reference.
2. **Experimental extensions** - the repository houses experimental extensions for different approaches. Extensions SHOULD support at least Python and TypeScript implementations and include (1) end-to-end working demonstrations and (2) detailed instructions for how others can integrate with them.
3. **Feedback from deployments** - the WG solicits deployment experiences and feedback from users of extensions to prioritize feature development and changes.

## Leadership

| Role | Name | Organization | GitHub | Term |
| - | - | - | - | - |
| Facilitator | Tapan Chugh | University of Washington | [@chughtapan](https://github.com/chughtapan) | Initial |
| Facilitator | Sam Morrow | GitHub | [@SamMorrowDrums](https://github.com/SamMorrowDrums) | Initial |
| Maintainer | Cliff Hall | Futurescale | [@cliffhall](https://github.com/cliffhall) | Initial |
| Core Maintainer | Kurtis Van Gent | Google | [@kurtisvg](https://github.com/kurtisvg) | Initial |

## Authority & Decision Rights

| Decision Type | Authority Level |
| - | - |
| Meeting logistics & scheduling | WG Leads (autonomous) |
| Proposal prioritization within WG | WG Leads (autonomous) |
| SEP triage & closure (in scope) | WG Leads (autonomous, with documented rationale) |
| Technical design within scope | WG consensus |
| Spec changes (additive) | WG consensus → Core Maintainer approval |
| Spec changes (breaking/fundamental) | WG consensus → Core Maintainer approval + wider review |
| Scope expansion | Core Maintainer approval required |
| WG Member approval | WG Member sponsors |

## Operations

| Meeting | Frequency | Duration | Purpose |
| - | - | - | - |
| Discussion | Weekly | TBD | Requirements alignment, approach review, experimental findings |

Meetings are published at [meet.modelcontextprotocol.io](https://meet.modelcontextprotocol.io/tag/progressive-disclosure-wg). Open to anyone. Join the [#progressive-disclosure-wg](https://discord.com/channels/1358869848138059966/1425903819186770064) channel on the [MCP Contributors Discord](/community/communication#discord).

## Discussion Topics

The following items form the WG's current work agenda. This list is not exhaustive and will evolve as the group identifies new areas of interest.

| Item | Status | Champion | Notes |
| - | - | - | - |
| Requirements alignment | In Progress | All facilitators | Review approaches, identify common requirements and gaps |
| Experimental findings repo section | Proposed | TBD | Dedicated repo section for implementations and evaluation results |
| MCP Grouping Convention v0.1 | Proposed | TBD | Documented pattern (not spec) for grouping of primitives |

## Lifecycle

**Current Status: Active Exploration**

### Retirement Criteria

* Problem space resolved (conventions established, absorbed into other WGs)
* Insufficient participation to maintain momentum
* Community consensus that grouping doesn't belong in MCP protocol scope

## Deliverables & Success Metrics

### Success Criteria

* **Short-term**: documented consensus on requirements and evaluation of existing approaches
* **Medium-term**: clear recommendation (convention vs. protocol extension vs. both)
* **Long-term**: interoperable grouping convention across MCP servers and clients

## Resources

* [Working group repo](https://github.com/modelcontextprotocol/progressive-disclosure-wg) - incubation space for the Progressive Disclosure Working Group

## Changelog

| Date | Change |
| - | - |
| 2026-09-21 | Renamed from Primitive Grouping to Progressive Disclosure and converted from Interest Group to Working Group ([meeting notes](https://github.com/modelcontextprotocol/modelcontextprotocol/discussions/3375)) |
| 2026-06-18 | Initial charter |