# Registry Charter
Source: https://modelcontextprotocol.io/community/working-groups/registry

Charter for the MCP Registry Working Group.

## Group Type

**Working Group**

## Mission Statement

The Registry Working Group exists to build and maintain the official MCP Registry — an open catalog and API for publicly available MCP servers — so that clients, sub-registries, and end users can discover, evaluate, and install servers with confidence. The WG owns the registry service, the `server.json` schema, the registry API specification, and the sub-registry ecosystem that further distributes server metadata.

## Scope

### In Scope

* **Registry Service**: Operation, reliability, and evolution of the hosted registry at `registry.modelcontextprotocol.io`, including uptime, monitoring, and incident response.
* **Registry API Specification**: The OpenAPI spec defining how any registry (official or private) exposes server metadata.
* **`server.json` Schema**: The standardized format for describing MCP server identity, packages, runtime configuration, and capabilities — coordinated with the Server Card WG to keep Server Card a coherent subset.
* **Client SDKs**: Generated or hand-maintained client libraries that make it easy for clients and sub-registries to integrate with the registry API.
* **Publishing & Trust**: Authentication flows (GitHub OAuth, GitHub OIDC, DNS/HTTP verification), namespace ownership, moderation tooling, and community-driven flagging.
* **Adoption & Outreach**: Documentation, onboarding guides, and outreach to drive catalog coverage.
* **Issue Triage & Automation**: Labeling system, triage, and contributor workflow for the registry repo.

### Out of Scope

* Any runtime-related MCP protocol specification aspects (owned by Core Maintainers and other WGs).
* Server Card format and discovery mechanism (owned by the Server Card WG; this WG coordinates on `server.json` alignment).
* Ranking/choosing between MCP server implementations on behalf of MCP clients or end-users.
* Hosting, distributing, or executing MCP server code or binaries — the registry is a metadata catalog, not a package registry.
* Any commitment to delivering an enterprise-ready or reusable registry implementation. The codebase supports this instance only and is not intended for external deployments.

### Related Groups

* **Server Card WG** — `server.json` and Server Card must stay aligned; the registry will expose Server Cards + local package-related metadata for published entries. Tight coordination required to avoid schema divergence.

## Leadership

| Role | Name | Organization | GitHub | Term |
| - | - | - | - | - |
| Lead | Radoslav Dimitrov | Stacklok | [@rdimitrov](https://github.com/rdimitrov) | Initial |

## Authority & Decision Rights

| Decision Type | Authority Level |
| - | - |
| Meeting logistics & scheduling | WG Leads (autonomous) |
| Proposal prioritization within WG | WG Leads (autonomous) |
| SEP triage & closure (in scope) | WG Leads (autonomous, with documented rationale) |
| Technical design within scope | WG consensus |
| Spec changes (additive) | WG consensus → Core Maintainer approval |
| Spec changes (breaking/fundamental) | WG consensus → Core Maintainer approval + wider review |
| Scope expansion | Core Maintainer approval required |
| WG Member approval | WG Member sponsors |

## Membership

| Name | Organization | GitHub | Discord | Level | Maintainer? |
| - | - | - | - | - | - |
| Radoslav Dimitrov | Stacklok | [@rdimitrov](https://github.com/rdimitrov) | dimitrovr | Lead | Yes |
| Tadas Antanavicius | PulseMCP | [@tadasant](https://github.com/tadasant) | tadasant\_ | WG Member | Yes |
| Bob Dickinson | TeamSpark | [@BobDickinson](https://github.com/BobDickinson) | rddthree | WG Member | Yes |
| Preeti Dewani | Ravenmail | [@pree-dew](https://github.com/pree-dew) | pree_dew | WG Member | No |

## Emeritus Membership

| Name | Organization | GitHub | Discord | Level | Maintainer? |
| - | - | - | - | - | - |
| Adam Jones | Anthropic | [@domdomegg](https://github.com/domdomegg) | domdomegg | WG Member | Yes |
| Toby Padilla | GitHub | [@toby](https://github.com/toby) | | WG Member | Yes |

## Operations

| Meeting | Frequency | Duration | Purpose |
| - | - | - | - |
| Working Session | Weekly | 30 min | Technical discussion, triage, and proposal review |

Discord: `#registry-dev`

## Resources

* Registry service repository: [modelcontextprotocol/registry](https://github.com/modelcontextprotocol/registry)

## Deliverables & Success Metrics

### Active Work Items

| Item | Status | Target Date | Champion |
| - | - | - | - |
| Server Card / `server.json` alignment | In Progress | Q2 2026 | [@tadasant](https://github.com/tadasant) |
| Uptime & monitoring automation | Planned | Q2 2026 | TBD |
| Issue triage automation & labeling system | Planned | Q2 2026 | TBD |
| Adoption outreach to popular server maintainers | Ideating | Q3 2026 | TBD |
| Cataloging specification support by clients and sub-registry products | Ideating | Q3 2026 | TBD |
| Client SDK generation / publication | Ideating | Q3 2026 | TBD |
| Registry API v1 GA | Ideating | TBD | TBD |

### Success Criteria

* Registry uptime ≥ 99.9% with automated monitoring and alerting.
* `server.json` schema and Server Card format aligned with no unintentional divergence.
* Majority of popular, publicly available MCP servers published to the registry.
* At least one client SDK (generated or maintained) available for registry consumers.
* Registry API v1 specification finalized and stable.
* Active sub-registry ecosystem consuming the official registry API.

## Changelog

| Date | Change |
| - | - |
| 2026-07-30 | @tadasant stepped down as Lead; @rdimitrov is now sole Lead (@tadasant remains a WG Member) |
| 2026-04-08 | Initial charter |