# SDK Working Group Charter
Source: https://modelcontextprotocol.io/community/working-groups/sdk

Charter for the MCP SDK Working Group.

## Group Type

**Working Group**

## Mission Statement

The SDK Working Group exists to keep the official MCP SDKs consistent, conformant, and current with the specification. It coordinates implementation of new protocol versions across languages, governs the [SDK Tiering System](/community/sdk-tiers), and establishes shared design patterns where sensible, so that developers get a coherent experience across SDKs while each remains idiomatic to its language.

## Scope

### In Scope

* **SDK Tiering**: Operating the [SDK Tiering System](/community/sdk-tiers), including reviewing tier advancement requests, applying relegation criteria, and maintaining the published tier assignments.
* **Official SDK Roster**: Evaluating proposals to add new official SDKs or retire existing ones.
* **Release Coordination**: Aligning Tier-1 SDK release plans with specification version dates so that protocol features land in SDKs on the timelines their tier requires.
* **Cross-SDK Design Guidance**: Recommending common patterns for SDK API surface, versioning, deprecation, error handling, and extension packaging, so that SDKs remain recognisably similar across languages while staying idiomatic.
* **Conformance Integration**: Working with the Conformance Testing project to ensure each official SDK runs the conformance suite and publishes results.
* **Maintainer Coordination**: Providing a forum for per-language SDK maintainers to share implementation experience and surface specification ambiguities back to Core Maintainers.

### Out of Scope

* **Per-SDK day-to-day maintenance**: Issue triage, PR review, and releases for an individual SDK remain the responsibility of that SDK's maintainers as listed in [MAINTAINERS.md](https://github.com/modelcontextprotocol/modelcontextprotocol/blob/main/MAINTAINERS.md).
* **Specification authorship**: Protocol changes are proposed through the [SEP process](/community/sep-guidelines) and owned by the relevant working group or Core Maintainers. The SDK WG implements accepted SEPs; it does not own spec sections.
* **Conformance test authoring**: The conformance test suite itself is owned by the [Conformance Testing](https://github.com/modelcontextprotocol/conformance) project.
* **Third-party and community SDKs**: SDKs outside the [modelcontextprotocol](https://github.com/modelcontextprotocol) organization are not governed by this group.

### Related Groups

* **[Transports WG](/community/working-groups/transports)**: Transport implementations are a substantial part of every SDK. The SDK WG coordinates with the Transports WG on rollout sequencing when transport SEPs land.
* **Conformance Testing**: Tier assignments depend on conformance scores. The SDK WG consumes conformance results and feeds back gaps in test coverage.
* **All specification-producing WGs**: The SDK WG is a downstream consumer of accepted SEPs and coordinates reference-implementation timing with the originating group.

## Leadership

| Role | Name | Organization | GitHub | Term |
| - | - | - | - | - |
| Lead | Felix Weinberger | Anthropic | [@felixweinberger](https://github.com/felixweinberger) | Ongoing |

## Authority & Decision Rights

| Decision Type | Authority Level |
| - | - |
| Meeting logistics & scheduling | WG Leads (autonomous) |
| Proposal prioritization within WG | WG Leads (autonomous) |
| SDK tier advancement or relegation | WG consensus |
| Cross-SDK design guidance | WG consensus (advisory to per-SDK maintainers) |
| Per-SDK releases, versioning, API design | That SDK's maintainers (autonomous) |
| Adding or retiring an official SDK | WG consensus → Core Maintainer approval |
| Changes to the tiering criteria | WG consensus → Core Maintainer approval |
| Scope expansion | Core Maintainer approval required |
| WG Member approval | WG Member sponsors |

## Membership

WG Members are the maintainers of each official SDK as recorded in [MAINTAINERS.md](https://github.com/modelcontextprotocol/modelcontextprotocol/blob/main/MAINTAINERS.md) and the corresponding roles in [modelcontextprotocol/access](https://github.com/modelcontextprotocol/access). Maintainers of any official SDK are WG Members by default.

## Operations

| Meeting | Frequency | Duration | Purpose |
| - | - | - | - |
| Working Session | Biweekly | 45 min | Release coordination, tier reviews, cross-SDK design |

Communication happens in the `#general-sdk-dev` Discord channel and the SDK Working Group category in [GitHub Discussions](https://github.com/modelcontextprotocol/modelcontextprotocol/discussions).

## Deliverables & Success Metrics

### Active Work Items

| Item | Status | Target Date | Champion |
| - | - | - | - |
| 2026-06-30 spec support across Tier-1 SDKs | Planning | 2026 Q3 | Per-SDK maintainers |
| Cross-SDK guidance for stateless transport adoption | In progress | 2026 Q2 | WG Leads |
| Quarterly tier review | Recurring | Quarterly | WG Leads |

### Success Criteria

* All official SDKs have a published tier and a passing conformance run on their default branch.
* Tier-1 SDKs ship support for each released specification version within the timeline their tier requires.
* Tier advancement and relegation decisions are recorded with rationale in GitHub Discussions.

## Changelog

| Date | Change |
| - | - |
| 2026-04-28 | Initial charter |