# Server Card Charter
Source: https://modelcontextprotocol.io/community/working-groups/server-card

Charter for the MCP Server Card Working Group.

## Group Type

**Working Group**

## Mission Statement

The Server Card Working Group exists to define mechanisms that facilitate discovery and usage of MCP servers via common discovery mechanisms, and to provide guidance on how this fits into broader AI standardization efforts around discovery. Concretely, the WG will define what constitutes an MCP Server Card, the standardized document format a Server Card must follow, and how clients discover a Server Card for a given server.

## Scope

### In Scope

* **Specification Work**: SEPs or extensions defining what constitutes an MCP Server Card and the specific format of the Server Card document.
* **Discovery Mechanism**: Specification of how an MCP Server Card document is discovered (well-known URL, resource-based discovery, etc.).
* **Cross-Ecosystem Coordination**: A recommendation to the [AI Card](https://github.com/Agent-Card/ai-card) effort on how to interact with MCP Server Cards.
* **Documentation**: Specification sections and guidance covering Server Card authoring and consumption.

### Out of Scope

* Changes to the MCP initialization handshake or transport layer.
* A general-purpose MCP server registry or catalog (owned by the Registry WG).
* Internationalization of Server Card content until an MCP-wide i18n approach is defined.

### Related Groups

* **Registry WG** — Server Card format should stay as close as possible to a subset of `server.json`; coordination required to avoid divergence.
* **AI Card effort** (external) — ongoing discussion on whether and how an AI Catalog can link directly to an MCP Server Card.

## Leadership

| Role | Name | Organization | GitHub | Term |
| - | - | - | - | - |
| Lead | David Soria Parra | Anthropic | [@dsp-ant](https://github.com/dsp-ant) | 6 months (ends Aug 14, 2026) |
| Lead | Sam Morrow Drums | GitHub | [@SamMorrowDrums](https://github.com/SamMorrowDrums) | 6 months (ends Aug 14, 2026) |

## Authority & Decision Rights

| Decision Type | Authority Level |
| - | - |
| Meeting logistics & scheduling | WG Leads (autonomous) |
| Proposal prioritization within WG | WG Leads (autonomous) |
| SEP triage & closure (in scope) | WG Leads (autonomous, with documented rationale) |
| Technical design within scope | WG consensus |
| Spec changes (additive) | WG consensus → Core Maintainer approval |
| Spec changes (breaking/fundamental) | WG consensus → Core Maintainer approval + wider review |
| Scope expansion | Core Maintainer approval required |
| WG Member approval | WG Member sponsors |

## Membership

| Name | Organization | GitHub | Discord | Level |
| - | - | - | - | - |
| David Soria Parra | Anthropic | [@dsp-ant](https://github.com/dsp-ant) | | Lead |
| Sam Morrow Drums | GitHub | [@SamMorrowDrums](https://github.com/SamMorrowDrums) | | Lead |
| Tadas Antanavicius | | [@tadasant](https://github.com/tadasant) | | WG Member |

## Operations

| Meeting | Frequency | Duration | Purpose |
| - | - | - | - |
| Working Session | Weekly | 60 min | Technical discussion, proposal review |

Discord: [#server-card-wg](https://discord.com/channels/1358869848138059966/1399986204405141534)

## Resources

* Experimental extension repository: [modelcontextprotocol/experimental-ext-server-card](https://github.com/modelcontextprotocol/experimental-ext-server-card)

## Deliverables & Success Metrics

### Active Work Items

| Item | Status | Target Date | Champion |
| - | - | - | - |
| [SEP-2127: MCP Server Cards](https://github.com/modelcontextprotocol/modelcontextprotocol/pull/2127) | Draft | End March | @dsp-ant |
| Reference implementation in Tier-1 SDKs | — | End April | TBD |

### Success Criteria

* Spec changes accepted by Core Maintainers.
* SDK implementations available.
* Real-world clients with reach implementing the proposal.
* Real-world servers with reach implementing the proposal.

## Changelog

| Date | Change |
| - | - |
| 2026-03-26 | Initial charter |