# Skills Over MCP Charter
Source: https://modelcontextprotocol.io/community/working-groups/skills-over-mcp

Charter for the MCP Skills Over MCP Working Group.

## Group Type

**Working Group**

## Mission Statement

The Skills Over MCP Working Group defines how "agent skills" — rich, structured
instructions for agent workflows — are discovered, distributed, and consumed through MCP.
Native skills support in host applications demonstrates strong demand, and the group
emerged from discussion on [SEP-2076 — Agent Skills as a First-Class MCP Primitive](https://github.com/modelcontextprotocol/modelcontextprotocol/pull/2076),
which raised open questions about whether existing MCP primitives suffice or what
conventions to standardize. The WG produces specification extensions, reference
implementations, and coordination artifacts because solutions touch the protocol spec,
registry schema, SDK implementations, and client behavior.

[SEP-2640 — Skills Extension](/seps/2640-skills-extension) is Final. The WG maintains
the official [Skills extension](/extensions/skills/overview)
(`io.modelcontextprotocol/skills`) in
[modelcontextprotocol/ext-skills](https://github.com/modelcontextprotocol/ext-skills).
Current work focuses on implementation support, interoperability, and evolution
of the published extension.

## Scope

### In Scope

* **Specification Work**: Maintain and evolve the Skills extension, with changes
  tracked in the [decision log](https://github.com/modelcontextprotocol/ext-skills/blob/main/docs/decisions.md);
  propose related core protocol changes through the SEP process
* **Reference Implementations**: SDK components and reference servers demonstrating
  skill discovery and consumption patterns
* **Cross-Cutting Concerns**: Coordination with Registry WG (skills discovery/distribution,
  registry schema changes), Agents IG (skill activation, server metadata consumption),
  [Progressive Disclosure WG](/community/working-groups/progressive-disclosure) (progressive disclosure patterns), and external projects including
  the [Agent Skills](https://agentskills.io/) spec (content format and well-known URI
  discovery), FastMCP, and PydanticAI
* **Documentation**: Specification sections and guidance covering skill authoring,
  discovery, and consumption

### Out of Scope

* **Registry schema decisions**: Schema ownership belongs to the Registry WG; this WG
  contributes requirements but does not own the schema
* **Client implementation mandates**: We can document patterns but not require specific
  client behavior
* **Plugin/bundle packaging**: Installable bundles (skills + servers + subagents +
  configuration as a single artifact) — surfaced by use cases but belongs to a broader
  packaging effort

### Related Groups

* **Agents IG** — How agents consume server metadata, skill activation
* **Registry WG** — Skills discovery/distribution, registry schema changes
* **[Progressive Disclosure WG](/community/working-groups/progressive-disclosure)** — Progressive disclosure patterns

## Leadership

| Role | Name | Organization | GitHub | Term |
| - | - | - | - | - |
| Lead | Ola Hungerford | Nordstrom / MCP Maintainer | [@olaservo](https://github.com/olaservo) | Initial |
| Lead | Peter Alexander | Core Maintainer | [@poita](https://github.com/poita) | Initial |
| Lead | Sambhav Kothari | Bloomberg / MCP Maintainer | [@sambhav](https://github.com/sambhav) | Initial |

## Authority & Decision Rights

| Decision Type | Authority Level |
| - | - |
| Meeting logistics & scheduling | WG Leads (autonomous) |
| Proposal prioritization within WG | WG Leads (autonomous) |
| SEP triage & closure (in scope) | WG Leads (autonomous, with documented rationale) |
| Technical design within scope | WG consensus |
| Spec changes (additive) | WG consensus → Core Maintainer approval |
| Spec changes (breaking/fundamental) | WG consensus → Core Maintainer approval + wider review |
| Scope expansion | Core Maintainer approval required |
| WG Member approval | WG Member sponsors |

## Membership

| Name | Organization | GitHub | Discord | Level |
| - | - | - | - | - |
| Ola Hungerford | Nordstrom / MCP Maintainer | [@olaservo](https://github.com/olaservo) | | Lead |
| Peter Alexander | Core Maintainer | [@poita](https://github.com/poita) | | Lead |
| Sambhav Kothari | Bloomberg / MCP Maintainer | [@sambhav](https://github.com/sambhav) | | Lead |
| Yu Yi | Google | [@erain](https://github.com/erain) | | Participant |
| Sunish Sheth | Databricks | [@sunishsheth2009](https://github.com/sunishsheth2009) | | Participant |
| Keith A Groves | Hyix | [@keithagroves](https://github.com/keithagroves) | | Participant |
| Peder Holdgaard Pedersen | Saxo Bank / MCP Maintainer | [@pederhp](https://github.com/pederhp) | | Participant |
| Sam Morrow | GitHub | [@SamMorrowDrums](https://github.com/SamMorrowDrums) | | Participant |
| Jacob MacDonald | Google | [@jakemac53](https://github.com/jakemac53) | | Participant |
| Jonathan Hefner | Independent / MCP Maintainer | [@jonathanhefner](https://github.com/jonathanhefner) | | Participant |
| Luca Chang | AWS / MCP Maintainer | [@LucaButBoring](https://github.com/LucaButBoring) | | Participant |
| Bob Dickinson | TeamSpark.ai / MCP Maintainer | [@BobDickinson](https://github.com/BobDickinson) | | Participant |
| Radoslav Dimitrov | Stacklok / MCP Maintainer | [@rdimitrov](https://github.com/rdimitrov) | | Participant |
| Juan Antonio Osorio | Stacklok | [@JAORMX](https://github.com/JAORMX) | | Participant |
| Kaxil Naik | Astronomer / Apache Airflow PMC | [@kaxil](https://github.com/kaxil) | | Participant |
| Cliff Hall | Futurescale | [@cliffhall](https://github.com/cliffhall) | | Participant |
| Haoyu Wang | Google | [@helloeve](https://github.com/helloeve) | | Participant |
| Nate Barbettini | Arcade.dev | [@nbarbettini](https://github.com/nbarbettini) | | Participant |

## Operations

| Meeting | Frequency | Duration | Purpose |
| - | - | - | - |
| Working Session | Weekly (Tuesdays) | 60 minutes | Technical discussion, pattern evaluation, proposal review; open to all participants |

Default start time is 9:00 AM Pacific. Sessions may occasionally be scheduled earlier to better accommodate non-US time zones.

Meetings are published at [meet.modelcontextprotocol.io](https://meet.modelcontextprotocol.io). Agendas are posted in advance per MCP meeting policy. Meeting notes are published to [Meeting Notes — Skills Over MCP WG](https://github.com/modelcontextprotocol/modelcontextprotocol/discussions/categories/meeting-notes-skills-over-mcp-wg).

Discord: [#skills-over-mcp-wg](https://discord.com/channels/1358869848138059966/1464745826629976084)

## Resources

* [Skills extension overview](/extensions/skills/overview) and [Final SEP-2640](/seps/2640-skills-extension)
* Specification and WG documents: [modelcontextprotocol/ext-skills](https://github.com/modelcontextprotocol/ext-skills)
* [Implementations](https://github.com/modelcontextprotocol/ext-skills/blob/main/docs/implementations.md) and [client support](/extensions/client-matrix)
* [Decision log](https://github.com/modelcontextprotocol/ext-skills/blob/main/docs/decisions.md) and [archived design work](https://github.com/modelcontextprotocol/ext-skills/tree/main/docs/archive)

## Deliverables & Success Metrics

### Completed Milestones

* [SEP-2640](/seps/2640-skills-extension) is **Final**, merged on September 13, 2026.
* The official specification is published in [ext-skills](https://github.com/modelcontextprotocol/ext-skills/blob/main/specification/beta/skills.mdx), with a [website overview](/extensions/skills/overview).
* [Skills conformance scenarios](https://github.com/modelcontextprotocol/conformance/pull/330) were merged on September 11, 2026.

### Current Work

Track proposals, implementation work, and coordination in
[ext-skills issues](https://github.com/modelcontextprotocol/ext-skills/issues),
with links to SDK or client issues where the implementation lives.
Owners, progress, and priorities are maintained there rather than in this charter.

### Success Criteria

* **Specification**: A published Resources-based Skills extension — achieved with Final SEP-2640.
* **Implementation**: SDK and host implementations that pass the applicable conformance scenarios.
* **Interoperability**: Independent MCP servers and clients that discover and load skills consistently.

## Changelog

| Date | Change |
| - | - |
| 2026-09-15 | Added @nbarbettini (Arcade.dev) as Participant |
| 2026-04-25 | Linked SEP-2640 in Active Work Items; added @helloeve (Google) as Participant |
| 2026-04-16 | Converted from Interest Group to Working Group |
| 2026-04-14 | Initial charter (formalized from [experimental-ext-skills](https://github.com/modelcontextprotocol/experimental-ext-skills) repo README, which served as the de facto charter before the charter process was established via [SEP-2149](https://github.com/modelcontextprotocol/modelcontextprotocol/pull/2149)) |
| 2026-02-01 | IG formed; experimental repo created |