# Tasks and Events Charter
Source: https://modelcontextprotocol.io/community/working-groups/tasks-events

Charter for the MCP Tasks and Events Working Group.

## Group Type

**Working Group**

## Mission Statement

The Tasks and Events Working Group exists to continue the development of Tasks, MCP's existing foundation for durable asynchronous execution, and to define how servers proactively notify clients of state changes. Today, clients learn about server-side updates by polling or holding an SSE connection open. This WG will specify a standardized callback mechanism—webhooks or similar—that lets servers push notifications when new data is available, with defined ordering guarantees that hold across all transports.

## Scope

### In Scope

* **Tasks**: Stabilization of the
  [`io.modelcontextprotocol/tasks`](https://github.com/modelcontextprotocol/modelcontextprotocol/pull/2663)
  extension and its promotion into the core MCP protocol, including collecting
  implementation feedback, resolving ambiguities, and evaluating proposed changes
  to its lifecycle.
* **Specification Work**: SEPs defining the trigger/callback mechanism, subscription lifecycle, delivery semantics, and event ordering guarantees.
* **Reference Implementations**: SDK components demonstrating server-initiated notifications and client-side callback handling.
* **Cross-Cutting Concerns**: Coordination with the Transports WG on transport-specific delivery behavior, and with the Agents IG on agent-backed use cases that depend on Tasks or event triggers.
* **Documentation**: The Tasks specification, and specification sections covering event-driven patterns and migration guidance from polling-based approaches.

### Out of Scope

* Changes to the transport wire format or session model (owned by the Transports WG).
* General-purpose pub/sub infrastructure beyond what the MCP protocol requires.
* Modifications to existing notification primitives (`notifications/resources/updated`, `notifications/tools/list_changed`, etc.) that do not relate to proactive server-initiated delivery.
* Evaluation of agent-backed MCP use cases and of a possible Agents Extension, which belongs to the Agents IG.

### Related Groups

* **[Transports WG](/community/working-groups/transports)** — delivery and ordering guarantees depend on transport capabilities; callback semantics must be coherent across stdio, Streamable HTTP, and future transports.
* **[Agents IG](/community/interest-groups/agents)** — agent-as-tool, remote-agent, and supervisor/sub-agent patterns depend on Tasks and on task completion notifications. The IG provides use cases and requirements, and this WG owns the protocol surface.

## Leadership

| Role | Name | Organization | GitHub | Term |
| - | - | - | - | - |
| Lead | Clare Liguori | Amazon Web Services | [@clareliguori](https://github.com/clareliguori) | Initial |
| Lead | Peter Alexander | - | [@poita](https://github.com/poita) | Initial |
| Lead | Luca Chang | Amazon Web Services | [@LucaButBoring](https://github.com/LucaButBoring) | Initial |
| Lead | Caitie McCaffrey | Microsoft | [@CaitieM20](https://github.com/CaitieM20) | Initial |

## Authority & Decision Rights

| Decision Type | Authority Level |
| - | - |
| Meeting logistics & scheduling | WG Leads (autonomous) |
| Proposal prioritization within WG | WG Leads (autonomous) |
| SEP triage & closure (in scope) | WG Leads (autonomous, with documented rationale) |
| Technical design within scope | WG consensus |
| Spec changes (additive) | WG consensus → Core Maintainer approval |
| Spec changes (breaking/fundamental) | WG consensus → Core Maintainer approval + wider review |
| Scope expansion | Core Maintainer approval required |
| WG Member approval | WG Member sponsors |

## Membership

| Name | Organization | GitHub | Discord | Level |
| - | - | - | - | - |
| Clare Liguori | Amazon Web Services | [@clareliguori](https://github.com/clareliguori) | | Lead |
| Peter Alexander | - | [@poita](https://github.com/poita) | | Lead |
| Luca Chang | Amazon Web Services | [@LucaButBoring](https://github.com/LucaButBoring) | | Lead |
| Caitie McCaffrey | Microsoft | [@CaitieM20](https://github.com/CaitieM20) | | Lead |

## Operations

| Meeting | Frequency | Duration | Purpose |
| - | - | - | - |
| Working Session | Weekly | 30 min | Technical discussion, proposal review |

Meetings are published at
[meet.modelcontextprotocol.io](https://meet.modelcontextprotocol.io).

## Resources

* Incubation repository: [modelcontextprotocol/experimental-ext-triggers-events](https://github.com/modelcontextprotocol/experimental-ext-triggers-events)
* Tasks extension repository:
  [modelcontextprotocol/ext-tasks](https://github.com/modelcontextprotocol/ext-tasks)
* Tasks specification:
  [SEP-2663: Tasks Extension](/seps/2663-tasks-extension)
* Events extension repository:
  [modelcontextprotocol/ext-events](https://github.com/modelcontextprotocol/ext-events)
* Events specification:
  [SEP-3415: Events Extension](/seps/3415-events-extension)

## Deliverables & Success Metrics

### Active Work Items

| Item | Status | Target Date | Champion |
| - | - | - | - |
| Tasks stabilization and core protocol promotion | In Progress | | [@LucaButBoring](https://github.com/LucaButBoring) |
| [SEP-3415: Events Extension](/seps/3415-events-extension) | Final | | [@poita](https://github.com/poita) |
| Reference implementation in Tier-1 SDKs | — | End April | TBD |

### Success Criteria

* Tasks is fully stabilized based on implementation feedback and promoted from an
  extension into the core MCP protocol.
* Lifecycle ambiguities and conformance gaps that block Tasks stabilization are
  resolved or explicitly dispositioned.
* An accepted SEP defining the trigger/callback mechanism and its subscription lifecycle.
* Reference implementations in at least two Tier-1 SDKs.
* Conformance test coverage for the new primitives.

## Changelog

| Date | Change |
| - | - |
| 2026-03-24 | Initial charter (as the Triggers and Events WG) |
| 2026-10-16 | Renamed to Tasks and Events WG. Tasks scope and its leads moved here from the Agents WG. |