# Transports Charter
Source: https://modelcontextprotocol.io/community/working-groups/transports

Charter for the MCP Transports Working Group.

## Group Type

**Working Group**

## Mission Statement

The Transports Working Group evolves MCP transport bindings and transport-adjacent
protocol architecture so implementations remain interoperable, scalable, reliable,
and easy to operate across local and remote deployments. The WG produces transport
proposals, SEPs, implementation evidence, and guidance. The
[working group repository](https://github.com/modelcontextprotocol/transports-wg)
maintains the WG's current technical focus, proposal strategy, and supporting detail
within these boundaries.

## Scope

### In Scope

* **Transport Bindings**: Framing, delivery, request and envelope metadata,
  cancellation and termination, connection lifecycle, backward compatibility, and
  the behavior of existing and future MCP transports. The current specification's
  [transport overview](/specification/draft/basic/transports) defines the boundary
  between a transport binding and core protocol semantics.
* **Scalability and Reliability**: Transport-level connection management, resource
  efficiency, multiplexing, load distribution, error handling, reconnection,
  resumption, and the delivery and ordering guarantees offered by a binding.
* **Transport-Adjacent Protocol Architecture**: Protocol-wide message-flow concerns
  required for scalable, interoperable bindings, including request association,
  per-request metadata, stateless operation, and migration from legacy initialization
  and transport-session models.
* **Transport Security**: Binding and envelope security requirements such as Origin
  validation, TLS, mTLS, and certificate handling, coordinated with the Security IG.
  Credential carriage is coordinated with the Auth IG.
* **Validation and Guidance**: Reference implementations, experiments, implementation
  evidence, and documentation needed to evaluate proposals and help implementers
  adopt agreed transport behavior. Supporting material is maintained in the upstream
  [proposals directory](https://github.com/modelcontextprotocol/transports-wg/tree/main/proposals).
  The WG contributes transport scenarios and requirements to the Conformance Testing
  project, whose maintainers own the conformance suite.
* **Cross-Cutting Coordination**: Transport implications of work owned by other MCP
  groups, without taking ownership of their application-layer features.

The upstream [mission statement](https://github.com/modelcontextprotocol/transports-wg#mission)
provides supporting context but cannot expand the boundaries in this charter.

### Out of Scope

* Application-layer behavior for MCP primitives such as tools, resources, prompts,
  tasks, agents, or events, including application state, application-session meaning,
  task lifecycle, and event or subscription semantics. The WG coordinates where those
  features depend on binding or message-flow behavior.
* Domain-specific extensions and implementation-specific product or business concerns.
* SDK APIs and implementation details unrelated to transports.
* Authorization protocol mechanics, credential and token semantics, application
  identity, and authorization policy. The WG coordinates with the relevant groups on
  how bindings carry agreed authorization data.
* Ownership of the MCP conformance suite. The WG contributes transport requirements
  and scenarios in coordination with its maintainers.

### Related Groups

* **[SDK WG](/community/working-groups/sdk)**: Official SDKs implement transport
  changes; the groups coordinate on feasibility, reference implementations, and
  rollout sequencing.
* **[Tasks and Events WG](/community/working-groups/tasks-events)**: The Tasks and
  Events WG owns Tasks and durable execution; the groups coordinate where these
  depend on multi-round-trip requests, request association, stateless operation, or
  binding behavior. Event callbacks, subscriptions, and application-level delivery
  semantics are owned by that group; Transports owns binding-specific carriage and
  guarantees.
* **[Auth IG](/community/interest-groups/auth)** and
  **[Security IG](/community/interest-groups/security)**: The groups coordinate on
  credential carriage and transport wire security while authorization mechanics and
  broader security requirements remain with the respective IGs.

## Leadership

The current WG Leads are [Kurtis Van Gent](https://github.com/kurtisvg) and
[Shaun Smith](https://github.com/evalstate).

## Authority & Decision Rights

| Decision Type | Authority Level |
| - | - |
| Meeting logistics & scheduling | WG Leads (autonomous) |
| Proposal prioritization within WG | WG Leads (autonomous) |
| SEP triage & closure (in scope) | WG Leads (autonomous, with documented rationale) |
| Technical design within scope | WG consensus |
| Spec changes (additive) | WG consensus → Core Maintainer approval |
| Spec changes (breaking/fundamental) | WG consensus → Core Maintainer approval + wider review |
| Scope expansion | Core Maintainer approval required |
| WG Member approval | WG Member sponsors |

## Membership

Current WG Members are listed in the upstream
[group membership roster](https://github.com/modelcontextprotocol/transports-wg/blob/main/GOVERNANCE.md#members).

## Operations

The WG holds a regular weekly meeting, with the current time and joining details listed
at [meet.modelcontextprotocol.io](https://meet.modelcontextprotocol.io). Topics are
discussed asynchronously in `#transports-wg` on the
[MCP Discord](https://discord.gg/modelcontextprotocol).

Work follows a problem-first workflow:

1. Create a core problem statement in the
   [working group repository](https://github.com/modelcontextprotocol/transports-wg) to
   align the WG on the problem and its requirements.
2. Work with other interested participants to define a solution.
3. Review and iterate on the solution to address WG feedback.
4. After the WG reaches consensus under its decision-making process, present the
   solution to Core Maintainers as an SEP through the
   [SEP process](/community/sep-guidelines).

## Resources

* [modelcontextprotocol/transports-wg](https://github.com/modelcontextprotocol/transports-wg)
  * [Proposals and decision records](https://github.com/modelcontextprotocol/transports-wg/tree/main/proposals)
  * [Meeting notes](https://github.com/modelcontextprotocol/transports-wg/tree/main/meetings)

## Deliverables & Success Metrics

### Active Work Items

See [open pull requests](https://github.com/modelcontextprotocol/transports-wg/pulls)
and the [`roadmaps/` directory](https://github.com/modelcontextprotocol/transports-wg/tree/main/roadmaps).

### Success Criteria

* Adopted transport-agnostic protocol behavior remains consistent across transports,
  while binding-specific differences are explicit and validated by implementation
  evidence and applicable conformance scenarios.
* Transport changes that affect official SDKs are coordinated with the SDK WG and have
  clear implementation guidance.
* Decisions, proposal status, and supporting rationale remain publicly discoverable in
  or linked from the working group repository.

## Changelog

| Date | Change |
| - | - |
| 2026-11-06 | The [WG roster](https://github.com/modelcontextprotocol/transports-wg/pull/71) lists Shaun Smith and Kurtis Van Gent as WG Leads. |
| 2026-08-23 | Initial charter |